# Anthropic SDK for Claude Models on Google Cloud (Anthropic managed)

[![NPM version](https://img.shields.io/npm/v/@anthropic-ai/google-cloud-sdk.svg?color=blue)](https://npmjs.org/package/@anthropic-ai/google-cloud-sdk)

This library provides convenient access to Claude Models on Google Cloud (Anthropic managed) — the first-party Claude API served through Google Cloud. It exposes the full Anthropic API surface and authenticates with a Google bearer token.

For the direct Claude API at api.anthropic.com, see [`@anthropic-ai/sdk`](https://github.com/anthropics/anthropic-sdk-typescript). For the `:rawPredict` publisher-model API, see [`@anthropic-ai/vertex-sdk`](https://github.com/anthropics/anthropic-sdk-typescript).

## Installation

```bash
npm install @anthropic-ai/google-cloud-sdk
```

## Usage

```ts
import { AnthropicGoogleCloud } from '@anthropic-ai/google-cloud-sdk';

const client = new AnthropicGoogleCloud({
  project: 'my-gcp-project', // or ANTHROPIC_GOOGLE_CLOUD_PROJECT
  workspaceId: 'wrkspc_...', // or ANTHROPIC_GOOGLE_CLOUD_WORKSPACE_ID
});

const message = await client.messages.create({
  model: 'claude-haiku-5-5',
  max_tokens: 1024,
  messages: [{ role: 'user', content: 'Hello, Claude!' }],
});

console.log(message.content);
```

See [`examples/`](examples) for runnable basic and streaming examples.

## Configuration

| Option        | Environment variable                  | Notes                                                                                                                                                                            |
| ------------- | ------------------------------------- | -------------------------------------------------------------------------------------------------------------------------------------------------------------------------------- |
| `project`     | `ANTHROPIC_GOOGLE_CLOUD_PROJECT`      | GCP project id, used to derive the base URL. When neither is set (and no `baseURL` is given), it is resolved lazily from your Google credentials at or before the first request. |
| `location`    | `ANTHROPIC_GOOGLE_CLOUD_LOCATION`     | GCP location. Optional — defaults to `global`.                                                                                                                                   |
| `workspaceId` | `ANTHROPIC_GOOGLE_CLOUD_WORKSPACE_ID` | Required when the base URL is derived, except for organization-level routes (`/v1/organizations/*`, `/v1/compliance/*`, `/v1/user_profiles`), which need none.                   |
| `baseURL`     | `ANTHROPIC_GOOGLE_CLOUD_BASE_URL`     | Overrides the base URL derived from `project` + `location` + `workspaceId`.                                                                                                      |
| `skipAuth`    | —                                     | Skips the bearer token, for gateways that authenticate upstream.                                                                                                                 |

When the project is resolved lazily, await `client.ready` to fail fast on misconfiguration instead of waiting for the first request.

## Authentication

Authentication uses a Google bearer token, resolved by precedence — an explicit `bearerTokenProvider`, then a [google-auth-library](https://www.npmjs.com/package/google-auth-library) `googleAuth` / `authClient`, then [Application Default Credentials](https://cloud.google.com/docs/authentication/application-default-credentials).

This client never uses the base SDK's Anthropic credential sources: `ANTHROPIC_API_KEY`, `ANTHROPIC_AUTH_TOKEN`, and profile config files are all ignored, and the only `Authorization` header it sends is the Google bearer token.

### Application Default Credentials

Set up ADC (e.g. `gcloud auth application-default login`) and the client fetches and refreshes a bearer token for you, no auth options needed.

### Custom Google credentials

Pass a `GoogleAuth` or `AuthClient` to override the default credential chain (for example to use impersonated credentials):

```ts
import { AnthropicGoogleCloud } from '@anthropic-ai/google-cloud-sdk';
import { GoogleAuth } from 'google-auth-library';

const client = new AnthropicGoogleCloud({
  project: 'my-gcp-project',
  workspaceId: 'wrkspc_...',
  googleAuth: new GoogleAuth({ scopes: 'https://www.googleapis.com/auth/cloud-platform' }),
});
```

### Bearer token provider

If you already mint Google access tokens yourself, supply a `bearerTokenProvider`. It is invoked on every request and takes precedence over `googleAuth` / `authClient` and ADC:

```ts
const client = new AnthropicGoogleCloud({
  project: 'my-gcp-project',
  workspaceId: 'wrkspc_...',
  bearerTokenProvider: async () => myTokenSource.getAccessToken(),
});
```

### Pre-authenticated proxy

If a gateway or proxy authenticates upstream on your behalf, set `skipAuth` to skip the bearer token (with an explicit `baseURL`, no `workspaceId` is needed):

```ts
const client = new AnthropicGoogleCloud({
  baseURL: 'https://my-proxy.example.com',
  skipAuth: true,
});
```
